---
title: Claude Mythos 5
url: https://platform.claude.com/docs/en/models/mythos-5/overview
description: "Claude Mythos 5 reference: the same model as Claude Fable 5, offered for defensive cybersecurity work to organizations verified through Anthropic's verification programs. Model IDs, specifications, pricing, and migration resources. Claude Mythos 5.2 is the current Mythos model."
---

**Verification required.** Released June 9, 2026.

Most capable model for cybersecurity and biology research

Model ID: `claude-mythos-5`

Context window: 1M tokens · Max output: 128K tokens · Input pricing: $10 / MTok · Output pricing: $50 / MTok

[Announcement](https://www.anthropic.com/news/claude-fable-5-mythos-5) · [Migration guide](https://platform.claude.com/docs/en/models/fable-5-2/migration-guide#migrating-from-claude-mythos-5-to-claude-mythos-5-2)

Claude Mythos 5 is available only to organizations verified through Anthropic’s verification programs, such as the [Cyber Verification Program](https://support.claude.com/articles/14604842). It has the same specifications and pricing as Claude Fable 5. To request access, apply to the program that covers your use case. [See Claude Fable 5](https://platform.claude.com/docs/en/models/fable-5/overview) · [How refusals and fallback work](https://platform.claude.com/docs/en/build-with-claude/refusals-and-fallback)

## How it compares

| Model | Context | Max output | Price / MTok | Thinking | Default effort | Knowledge cutoff |
| :---- | :---- | :---- | :---- | :---- | :---- | :---- |
| [Claude Fable 5.2](https://platform.claude.com/docs/en/models/fable-5-2/overview) | 1M | 128K | $8 / $40 | Adaptive (always on) | `high` | Jun 2026 |
| **Claude Mythos 5** (this model) | 1M | 128K | $10 / $50 | Adaptive (always on) | `high` | Jan 2026 |
| [Claude Opus 5.6](https://platform.claude.com/docs/en/models/opus-5-6/overview) | 1M | 128K | $4 / $20 | Adaptive (always on) | `medium` | Oct 2026 |
| [Claude Sonnet 5.6](https://platform.claude.com/docs/en/models/sonnet-5-6/overview) | 1M | 128K | $2 / $10 | Adaptive (always on) | `medium` | Oct 2026 |
| [Claude Haiku 5.5](https://platform.claude.com/docs/en/models/haiku-5-5/overview) | 1M | 128K | From $0.10 / $0.50 | Adaptive | `medium` | Jun 2026 |

* **Context:** 1M tokens is roughly 555k words or 2.5M Unicode characters on the current tokenizer (introduced with Claude Opus 4.7); models before it fit about 750k words in 1M tokens. 200k tokens is roughly 150k words.
* **Max output:** Synchronous Messages API limit. On the Message Batches API, Claude Opus 5.5, Claude Opus 5, Claude Sonnet 5.5, Claude Sonnet 5, Claude Haiku 5.5, Claude Opus 4.8, Claude Opus 4.7, Claude Opus 4.6, and Claude Sonnet 4.6 support up to 300k output tokens with the output-300k-2026-03-24 beta header.
* **Price / MTok:** Input / output, base price per million tokens. Batch API requests are 50% off; prompt caching reads cost 10% of the base input price (2.5% on Claude Fable 5.2, Claude Mythos 5.2, Claude Fable 5.1, and Claude Mythos 5.1, 5% on Claude Opus 5.6, Claude Opus 5.5, Claude Sonnet 5.6, and Claude Sonnet 5.5). See Pricing for the full list.
* **Thinking:** Adaptive thinking lets the model decide how much to think, steered by effort. Extended thinking is the manual budget\_tokens mode on earlier models.
* **Default effort:** The effort parameter’s default on the Claude API. Models without a value don’t support the parameter.
* **Knowledge cutoff:** Reliable knowledge cutoff: the date through which the model’s knowledge is most extensive and reliable.

## Specifications

### Model IDs

| Platform | Model ID |
| :---- | :---- |
| Claude API | `claude-mythos-5` |
| [Amazon Bedrock](https://platform.claude.com/docs/en/build-with-claude/claude-in-amazon-bedrock) | `anthropic.claude-mythos-5` |
| [Claude Models on Google Cloud (Google managed)](https://platform.claude.com/docs/en/build-with-claude/claude-models-on-google-cloud/google-managed) | `claude-mythos-5` |
| [Microsoft Foundry](https://platform.claude.com/docs/en/build-with-claude/claude-in-microsoft-foundry) | `claude-mythos-5` |
| [Claude Models on Google Cloud (Anthropic managed)](https://platform.claude.com/docs/en/build-with-claude/claude-models-on-google-cloud/anthropic-managed) | `claude-mythos-5` |

### Pricing

| Feature | Value |
| :---- | :---- |
| Input | $10 / MTok |
| Output | $50 / MTok |
| [5m cache write](https://platform.claude.com/docs/en/build-with-claude/prompt-caching) | $12.50 / MTok |
| [1h cache write](https://platform.claude.com/docs/en/build-with-claude/prompt-caching) | $20 / MTok |
| [Cache read](https://platform.claude.com/docs/en/build-with-claude/prompt-caching) | $1 / MTok |
| [Batch API](https://platform.claude.com/docs/en/build-with-claude/batch-processing) | 50% discount on input and output |

[Full price list](https://platform.claude.com/docs/en/about-claude/pricing)

### Capabilities

| Feature | Value |
| :---- | :---- |
| [Context window](https://platform.claude.com/docs/en/build-with-claude/context-windows) | 1M tokens |
| Max output | 128K tokens |
| [Thinking](https://platform.claude.com/docs/en/build-with-claude/thinking) | Adaptive (always on) |
| [Default effort](https://platform.claude.com/docs/en/build-with-claude/effort) | `high` |
| Input → output | Text and images → text |
| Reliable knowledge cutoff | Jan 2026 |
| Training data cutoff | Jan 2026 |

### Availability

| Feature | Value |
| :---- | :---- |
| [Status](https://platform.claude.com/docs/en/about-claude/model-deprecations) | Active (verification required) |
| Released | June 9, 2026 |
| Retirement | Not sooner than June 9, 2027 |
| Platforms | Claude API, [Amazon Bedrock](https://platform.claude.com/docs/en/build-with-claude/claude-in-amazon-bedrock), [Claude Models on Google Cloud (Google managed)](https://platform.claude.com/docs/en/build-with-claude/claude-models-on-google-cloud/google-managed), [Microsoft Foundry](https://platform.claude.com/docs/en/build-with-claude/claude-in-microsoft-foundry), [Claude Models on Google Cloud (Anthropic managed)](https://platform.claude.com/docs/en/build-with-claude/claude-models-on-google-cloud/anthropic-managed) |

## Resources

<CardGroup cols={3}>
  <Card title="Migrate to Claude Mythos 5.2" icon="arrows-left-right" href="https://platform.claude.com/docs/en/models/fable-5-2/migration-guide#migrating-from-claude-mythos-5-to-claude-mythos-5-2">
    What changes when moving from Claude Mythos 5 to Claude Mythos 5.2.
  </Card>

  <Card title="Claude Mythos 5.2" icon="arrow-right" href="https://platform.claude.com/docs/en/models/mythos-5-2/overview">
    The current Mythos model: overview, specs, and resources.
  </Card>
</CardGroup>

## Reference

<CardGroup cols={3}>
  <Card title="System card" icon="file" href="https://www.anthropic.com/claude-fable-5-mythos-5-system-card">
    Safety evaluations and deployment decisions for Claude Fable 5 and Claude Mythos 5.
  </Card>

  <Card title="Pricing" icon="coins" href="https://platform.claude.com/docs/en/about-claude/pricing">
    Full price list, including batch discounts and prompt caching rates.
  </Card>

  <Card title="Model IDs and versioning" icon="fingerprint" href="https://platform.claude.com/docs/en/about-claude/models/model-ids-and-versions">
    How model IDs, aliases, and pinned snapshots work.
  </Card>

  <Card title="Model deprecations" icon="clock" href="https://platform.claude.com/docs/en/about-claude/model-deprecations">
    Lifecycle status and retirement commitments for every Claude model.
  </Card>
</CardGroup>